# Computer Toolset Quickstart

The minimal VNC example of Claude's computer toolset (`computer_toolset_20260801`), in Python and TypeScript. You declare one toolset entry in `tools`. The model calls each desktop action (`screenshot`, `left_click`, `type` and the rest) as its own tool, and a driver runs those calls on a desktop.

The driver is a few hundred lines. It drives one desktop over VNC (the RFB protocol) and implements ten of the toolset's tools. It shows the interface. It is not production code.

| File | What it is |
| --- | --- |
| `run.py` / `run.ts` | The quickstart: builds the example driver, hands it to the tool runner and prints the model's messages. Start here. |
| `exercise.py` / `exercise.ts` | The same toolset driven without a model: sends the calls a model would send to your VNC server and prints what the model would see. |
| `vnc_computer.py` / `vnc-computer.ts` | The example driver: a subclass of the SDK's abstract computer toolset, one desktop over raw RFB. |

> [!WARNING]
> What is on the screen steers what the model does next, and a focused terminal runs whatever it types. Run this against a throwaway desktop inside a sandbox, not against your own.
>
> The server runs without a password, so keep it on localhost (`-localhost`, in both commands below); from a container, publish its port to the host's loopback only (`-p 127.0.0.1:5900:5900`).
>
> Before you point it at anything else, read "Running a computer toolset safely" in the SDK's tool helper docs: [Python](https://github.com/anthropics/anthropic-sdk-python/blob/main/computer-toolset.md#running-a-computer-toolset-safely), [TypeScript](https://github.com/anthropics/anthropic-sdk-typescript/blob/main/computer-toolset.md#running-a-computer-toolset-safely).

## Install

You need:

- an Anthropic API key in `ANTHROPIC_API_KEY`;
- an Anthropic SDK with the computer toolset helpers: `anthropic` 2.0 or later in Python (`anthropic.tools.computer`), `@anthropic-ai/sdk` 1.0 or later in TypeScript (`@anthropic-ai/sdk/helpers/beta/toolsets`). `requirements.txt` and `package.json` pin them;
- Python 3.10+ or Node.js 20+;
- a VNC server without a password, on a screen no larger than 1920×1200. TigerVNC's `Xvnc` is one process and needs nothing else (`apt install tigervnc-standalone-server`); `-SecurityTypes None` turns off the password it asks for by default:

```bash
Xvnc :1 -geometry 1280x800 -depth 24 -SecurityTypes None -localhost -rfbport 5900 &
DISPLAY=:1 xterm -geometry 160x50 &
```

`x11vnc` in front of an existing X display also works (`x11vnc -display :0 -nopw -localhost -forever`). It polls the screen, so a screenshot taken right after an input can show the screen from before it, and the model then repeats the action or takes another screenshot.

```bash
cd computer-toolset/python
python -m venv .venv && source .venv/bin/activate
pip install -r requirements.txt
```

```bash
cd computer-toolset/typescript
npm install
```

## Run

```bash
python run.py "Open a terminal, run date, and tell me today's date and time zone"     # Python
npm run start -- "Open a terminal, run date, and tell me today's date and time zone"  # TypeScript
```

The whole command line is the task. `run.ts` reads no options, so even `--help` goes to the model. `run.py` answers `--help` itself.

It prints each of the model's messages as it arrives: its tool calls, then its final answer. `run` uses only the SDK's abstract toolset, so another driver works the same way: build it, pass it in `tools`, loop over the tool runner, and close it when the loop ends.

Before each action other than a screenshot, `run` shows you the call and runs it only if you answer `y`. It does this through the toolset's `confirm` option. `exercise` passes a `confirm` that approves every call.

| Variable | Effect |
| --- | --- |
| `VNC_HOST` | The VNC server's host. Default: `127.0.0.1`. |
| `VNC_PORT` | The VNC server's port. Default: `5900`. |
| `MODEL` | The model to run. Default: `claude-sonnet-5-5`. |

## Exercise the toolset without a model

`exercise` needs no API key. It connects the driver to the VNC server and sends the calls a model would send, through the entry point the tool runner uses:

```bash
python exercise.py        # Python
npm run exercise          # TypeScript
```

It prints each `tool_result` as the model would see it, the screenshot's bytes elided. Six calls are answered: `screenshot`, a `left_click` at the screen's centre, `type`, `key`, `wait` and a second `screenshot` (retried for a few seconds if the server lags). Two are refused with `is_error`: a `left_click` one pixel off the screen, and `zoom`, which the driver leaves out.

It exits non-zero if any call comes back differently.

## What the example driver implements, and what it leaves out

Implemented: `screenshot` (the whole screen, as it is), `left_click`, `right_click`, `double_click`, `triple_click`, `mouse_move`, `scroll`, `type`, `key` (a name such as `Return` or `Page_Up`, a single character, or a chord such as `ctrl+s`) and `wait`. The SDK supplies the rest: the tool schemas, the refusal of tools the driver doesn't implement, and the tool runner.

A click without a coordinate acts where the pointer last was, and a modifier chord in a click's `text` is held during it.

Left out:

- every other tool: `zoom`, `left_click_drag`, `left_mouse_down`, `left_mouse_up`, `middle_click`, `hold_key` and `cursor_position`;
- scaling: the screen is sent as it is, and the driver refuses a screen wider than 1920 or taller than 1200 when it connects. A larger screen may need scaling to fit the model's image limits, and then the coordinates scaled back;
- a VNC password and servers older than RFB 3.7: the driver speaks RFB 3.7 or newer to a server that offers the `None` security type;
- an encoding other than Raw: each screenshot moves the whole screen uncompressed, about 4 MB at 1280×800, which is fine on localhost and slow elsewhere;
- a screen that changes size while the driver is connected;
- a letter under a held shift: `shift+a` types `a`;
- a bound on `wait`: the driver sleeps for whatever duration the model asks;
- recovery when the server stops answering: a screenshot waits 10 seconds, then fails, and so does every later one. Reconnect by building a new driver.

A production driver needs most of this list. The SDK guide linked above covers each part.
